# CLAUDE.md

## Commands

```bash
bun test                # Run tests
bun run typecheck       # TypeScript type checking
bun run format          # Format with prettier
bun run format:check    # Check formatting
```

## What This Is

A GitHub Action that lets Claude respond to `@claude` mentions on issues/PRs (tag mode) or run tasks via `prompt` input (agent mode). Mode is auto-detected: if `prompt` is provided, it's agent mode; if triggered by a comment/issue event with `@claude`, it's tag mode. See `src/modes/detector.ts`.

## How It Runs

Single entrypoint: `src/entrypoints/run.ts` orchestrates everything — prepare (auth, permissions, trigger check, branch/comment creation), install Claude Code CLI, execute Claude via `base-action/` functions (imported directly, not subprocess), then cleanup (update tracking comment, write step summary). SSH signing cleanup and token revocation are separate `always()` steps in `action.yml`.

`base-action/` is also published standalone as `@anthropic-ai/claude-code-base-action`. Don't break its public API. It reads config from `INPUT_`-prefixed env vars (set by `action.yml`), not from action inputs directly.

## Key Concepts

**Auth priority**: `github_token` input (user-provided) > GitHub App OIDC token (default). The `claude_code_oauth_token` and `anthropic_api_key` are for the Claude API, not GitHub. Token setup lives in `src/github/token.ts`.

**Mode lifecycle**: `detectMode()` in `src/modes/detector.ts` picks the mode name ("tag" or "agent"). Trigger checking and prepare dispatch are inlined in `run.ts`: tag mode calls `prepareTagMode()` from `src/modes/tag/`, agent mode calls `prepareAgentMode()` from `src/modes/agent/`.

**Prompt construction**: Tag mode's `prepareTagMode()` builds the prompt by fetching GitHub data (`src/github/data/fetcher.ts`), formatting it as markdown (`src/github/data/formatter.ts`), and writing it to a temp file via `createPrompt()`. Agent mode writes the user's prompt directly. The prompt includes issue/PR body, comments, diff, and CI status. This is the most important part of the action — it's what Claude sees.

## Things That Will Bite You

- **Strict TypeScript**: `noUnusedLocals` and `noUnusedParameters` are enabled. Typecheck will fail on unused variables.
- **Discriminated unions for GitHub context**: `GitHubContext` is a union type — call `isEntityContext(context)` before accessing entity-specific fields like `context.issue` or `context.pullRequest`.
- **Token lifecycle matters**: The GitHub App token is obtained early and revoked in a separate `always()` step in `action.yml`. If you move token revocation into `run.ts`, it won't run if the process crashes. Same for SSH signing cleanup.
- **Error phase attribution**: The catch block in `run.ts` uses `prepareCompleted` to distinguish prepare failures from execution failures. The tracking comment shows different messages for each.
- **`action.yml` outputs reference step IDs**: Outputs like `execution_file`, `branch_name`, `github_token` reference `steps.run.outputs.*`. If you rename the step ID, update the outputs section too.
- **Integration testing** happens in a separate repo (`install-test`), not here. The tests in this repo are unit tests.

## Code Conventions

- Runtime is Bun, not Node. Use `bun test`, not `jest`.
- `moduleResolution: "bundler"` — imports don't need `.js` extensions.
- GitHub API calls should use retry logic (`src/utils/retry.ts`).
- MCP servers are auto-installed at runtime to `~/.claude/mcp/github-{type}-server/`.

## Security hardening for GitHub Actions

Workflow jobs in this repository that call Claude run with three protections. Keep them when you add or edit a workflow.

1. **Egress-firewall runner.** The job has `runs-on: ubuntu-24.04-firewall`, a GitHub-hosted runner that filters the job's outbound network traffic. Do not move a job that calls Claude to another runner.
2. **Network allow list.** `.github/egress-firewall.yaml` lists the hosts those jobs may reach, besides any that GitHub's firewall allows by default. Keep `mode: enforce`, which is what makes the firewall block the rest. Follow that file's header when you add a host.
3. **Auto permission mode.** Every step that runs the Claude Code action (`uses: anthropics/claude-code-action`, or this repository's own `./` and `./base-action`) passes `--permission-mode auto` in `claude_args`. A tool call that needs permission and that the allowed tools do not cover then runs only if Claude Code's safety review passes it. Allow only the tools the job needs, and keep any `--disallowedTools` list a step has. Use `claude-opus-4-6` or a newer model: on an older one Claude Code falls back to its default permission mode.

The action starts sessions in auto mode by default (`src/modes/permission-mode.ts`), except with `allowed_non_write_users`, `allowed_bots`, a custom `ANTHROPIC_BASE_URL`, `path_to_claude_code_executable`, or a `settings` input that sets a base URL or another mode or is a file path. Workflows here still pass the flag, so that the check below can see it and a change to the default can't weaken them.

`.github/workflows/workflow-hardening.yml` fails when a job that runs the Claude Code action or mentions `ANTHROPIC_FEDERATION_RULE_ID` breaks protection 1 or 3, or when the allow list is missing, empty, not `mode: enforce`, or names a host with `*`. It cannot see a job that calls Claude another way, so check new workflows by hand too. If a job cannot meet protection 1 or 3, add it with the reason to the matching exemption table in `.github/scripts/check_workflow_hardening.py`. A job in `EXEMPT_FROM_AUTO_MODE` must set no permission mode at all. Do not skip or weaken the check.

Keep each workflow's `permissions:` block minimal, and never print tokens or environment variables in workflow logs.
