# Contributor Covenant Code of Conduct

## Our Pledge

We as members, contributors, and leaders pledge to make participation in our
community a harassment-free experience for everyone, regardless of age, body
size, visible or invisible disability, ethnicity, sex characteristics, gender
identity and expression, level of experience, education, socio-economic status,
nationality, personal appearance, race, religion, or sexual identity
and orientation.

We pledge to act and interact in ways that contribute to an open, welcoming,
diverse, inclusive, and healthy community.

## Our Standards

Examples of behavior that contributes to a positive environment for our
community include:

- Demonstrating empathy and kindness toward other people
- Being respectful of differing opinions, viewpoints, and experiences
- Giving and gracefully accepting constructive feedback
- Accepting responsibility and apologizing to those affected by our mistakes,
  and learning from the experience
- Focusing on what is best not just for us as individuals, but for the
  overall community

Examples of unacceptable behavior include:

- The use of sexualized language or imagery, and sexual attention or
  advances of any kind
- Trolling, insulting or derogatory comments, and personal or political attacks
- Public or private harassment
- Publishing others' private information, such as a physical or email
  address, without their explicit permission
- Other conduct which could reasonably be considered inappropriate in a
  professional setting

## Enforcement Responsibilities

Community leaders are responsible for clarifying and enforcing our standards of
acceptable behavior and will take appropriate and fair corrective action in
response to any behavior that they deem inappropriate, threatening, offensive,
or harmful.

Community leaders have the right and responsibility to remove, edit, or reject
comments, commits, code, wiki edits, issues, and other contributions that are
not aligned to this Code of Conduct, and will communicate reasons for moderation
decisions when appropriate.

## Scope

This Code of Conduct applies within all community spaces, and also applies when
an individual is officially representing the community in public spaces.
Examples of representing our community include using an official e-mail address,
posting via an official social media account, or acting as an appointed
representative at an online or offline event.

## Enforcement

Instances of abusive, harassing, or otherwise unacceptable behavior may be
reported to the community leaders responsible for enforcement at
claude-code-action-coc@anthropic.com.
All complaints will be reviewed and investigated promptly and fairly.

All community leaders are obligated to respect the privacy and security of the
reporter of any incident.

## Enforcement Guidelines

Community leaders will follow these Community Impact Guidelines in determining
the consequences for any action they deem in violation of this Code of Conduct:

### 1. Correction

**Community Impact**: Use of inappropriate language or other behavior deemed
unprofessional or unwelcome in the community.

**Consequence**: A private, written warning from community leaders, providing
clarity around the nature of the violation and an explanation of why the
behavior was inappropriate. A public apology may be requested.

### 2. Warning

**Community Impact**: A violation through a single incident or series
of actions.

**Consequence**: A warning with consequences for continued behavior. No
interaction with the people involved, including unsolicited interaction with
those enforcing the Code of Conduct, for a specified period of time. This
includes avoiding interactions in community spaces as well as external channels
like social media. Violating these terms may lead to a temporary or
permanent ban.

### 3. Temporary Ban

**Community Impact**: A serious violation of community standards, including
sustained inappropriate behavior.

**Consequence**: A temporary ban from any sort of interaction or public
communication with the community for a specified period of time. No public or
private interaction with the people involved, including unsolicited interaction
with those enforcing the Code of Conduct, is allowed during this period.
Violating these terms may lead to a permanent ban.

### 4. Permanent Ban

**Community Impact**: Demonstrating a pattern of violation of community
standards, including sustained inappropriate behavior, harassment of an
individual, or aggression toward or disparagement of classes of individuals.

**Consequence**: A permanent ban from any sort of public interaction within
the community.

## Attribution

This Code of Conduct is adapted from the [Contributor Covenant][homepage],
version 2.0, available at
https://www.contributor-covenant.org/version/2/0/code_of_conduct.html.

Community Impact Guidelines were inspired by [Mozilla's code of conduct
enforcement ladder](https://github.com/mozilla/diversity).

[homepage]: https://www.contributor-covenant.org

For answers to common questions about this code of conduct, see the FAQ at
https://www.contributor-covenant.org/faq. Translations are available at
https://www.contributor-covenant.org/translations.
