# Contributing to Claude Code Action

Thank you for your interest in contributing to Claude Code Action! This document provides guidelines and instructions for contributing to the project.

## Getting Started

### Prerequisites

- [Bun](https://bun.sh/) runtime
- [Docker](https://www.docker.com/) (for running GitHub Actions locally)
- [act](https://github.com/nektos/act) (installed automatically by our test script)
- An Anthropic API key (for testing)

### Setup

1. Fork the repository on GitHub and clone your fork:

   ```bash
   git clone https://github.com/your-username/claude-code-action.git
   cd claude-code-action
   ```

2. Install dependencies:

   ```bash
   bun install
   ```

3. Set up your Anthropic API key:
   ```bash
   export ANTHROPIC_API_KEY="your-api-key-here"
   ```

## Development

### Available Scripts

- `bun test` - Run all tests
- `bun run typecheck` - Type check the code
- `bun run format` - Format code with Prettier
- `bun run format:check` - Check code formatting

## Testing

### Running Tests Locally

1. **Unit Tests**:

   ```bash
   bun test
   ```

## Pull Request Process

1. Create a new branch from `main`:

   ```bash
   git checkout -b feature/your-feature-name
   ```

2. Make your changes and commit them:

   ```bash
   git add .
   git commit -m "feat: add new feature"
   ```

3. Run tests and formatting:

   ```bash
   bun test
   bun run typecheck
   bun run format:check
   ```

4. Push your branch and create a Pull Request:

   ```bash
   git push origin feature/your-feature-name
   ```

5. Ensure all CI checks pass. On a pull request from a fork, checks usually start only after a maintainer approves them, and jobs that call Claude are skipped.

6. Request review from maintainers

### Breaking changes

Add the `breaking-change` label if a workflow that works today could fail or behave differently after upgrading, with no change on the workflow's side. Workflows on `@v1` get each release straight away, so this is their only warning.

Labeled pull requests go in their own section of the release notes, and the release title says `(breaking changes)`. The notes show only the pull request's title, so make it say what changes.

### For Maintainers: Pull Requests from Outside Contributors

These steps are for pull requests from forks whose author does not have write access.

1. Review the changes, including any to workflow files and test scripts.
2. Select **Approve and run**, which starts every waiting workflow. `ci.yml` runs the tests, type check and format check. GitHub gives these runs a read-only token and no secrets. New commits can need a new approval.
3. Check the result. Jobs that call Claude, such as `claude-review.yml` and the ones in `test-*.yml`, show as skipped, which doesn't mean they passed. The `test-*.yml` jobs run on `main` after the merge.

Mentioning `@claude` on a pull request from a fork does nothing in this repository: `claude.yml` skips its Claude job. Don't work around that by pushing the fork's commits to a branch here, because Claude then trusts them as yours. See [Running code from pull requests](./docs/security.md#running-code-from-pull-requests).

## Action Development

### Testing Your Changes

When modifying the action:

1. Test in a real GitHub Actions workflow by:
   - Creating a test repository
   - Using your branch as the action source:
     ```yaml
     uses: your-username/claude-code-action@your-branch
     ```

### Debugging

- Use `console.log` for debugging in development
- Check GitHub Actions logs for runtime issues
- Use `act` with `-v` flag for verbose output:
  ```bash
  act push -v --secret ANTHROPIC_API_KEY="$ANTHROPIC_API_KEY"
  ```

## Common Issues

### Docker Issues

Make sure Docker is running before using `act`. You can check with:

```bash
docker ps
```
