![Claude Code Action responding to a comment](https://github.com/user-attachments/assets/1d60c2e9-82ed-4ee5-b749-f9e021c85f4d)

# Claude Code Action

A general-purpose [Claude Code](https://claude.ai/code) action for GitHub PRs and issues that can answer questions and implement code changes. This action intelligently detects when to activate based on your workflow context—whether responding to @claude mentions, issue assignments, or executing automation tasks with explicit prompts. It supports multiple authentication methods including Anthropic direct API (API key or workload identity federation), Amazon Bedrock, Google Vertex AI, and Microsoft Foundry.

## Features

- 🎯 **Intelligent Mode Detection**: Automatically selects the appropriate execution mode based on your workflow context—no configuration needed
- 🤖 **Interactive Code Assistant**: Claude can answer questions about code, architecture, and programming
- 🔍 **Code Review**: Analyzes PR changes and suggests improvements
- ✨ **Code Implementation**: Can implement simple fixes, refactoring, and even new features
- 💬 **PR/Issue Integration**: Works seamlessly with GitHub comments and PR reviews
- 🛠️ **Flexible Tool Access**: Access to GitHub APIs and file operations (additional tools can be enabled via configuration)
- 📋 **Progress Tracking**: Visual progress indicators with checkboxes that dynamically update as Claude completes tasks
- 📊 **Structured Outputs**: Get validated JSON results that automatically become GitHub Action outputs for complex automations
- 🏃 **Runs on Your Infrastructure**: The action executes entirely on your own GitHub runner (Anthropic API calls go to your chosen provider)
- ⚙️ **Simplified Configuration**: Unified `prompt` and `claude_args` inputs provide clean, powerful configuration aligned with Claude Code SDK

## 📦 Upgrading from v0.x?

**See our [Migration Guide](./docs/migration-guide.md)** for step-by-step instructions on updating your workflows to v1.0. The new version simplifies configuration while maintaining compatibility with most existing setups.

## Quickstart

The easiest way to set up this action is through [Claude Code](https://claude.ai/code) in the terminal. Just open `claude` and run `/install-github-app`.

This command will guide you through setting up the GitHub app and required secrets.

**Note**:

- You must be a repository admin to install the GitHub app and add secrets
- This quickstart method is only available for direct Anthropic API users. For AWS Bedrock, Google Vertex AI, or Microsoft Foundry setup, see [docs/cloud-providers.md](./docs/cloud-providers.md).

## 📚 Solutions & Use Cases

Looking for specific automation patterns? Check our **[Solutions Guide](./docs/solutions.md)** for complete working examples including:

- **🔍 Automatic PR Code Review** - Full review automation
- **📂 Path-Specific Reviews** - Trigger on critical file changes
- **👥 External Contributor Reviews** - Special handling for new contributors
- **📝 Custom Review Checklists** - Enforce team standards
- **🔄 Scheduled Maintenance** - Automated repository health checks
- **🏷️ Issue Triage & Labeling** - Automatic categorization
- **📖 Documentation Sync** - Keep docs updated with code changes
- **🔒 Security-Focused Reviews** - OWASP-aligned security analysis
- **📊 DIY Progress Tracking** - Create tracking comments in automation mode

Each solution includes complete working examples, configuration details, and expected outcomes.

## Documentation

- **[Solutions Guide](./docs/solutions.md)** - **🎯 Ready-to-use automation patterns**
- **[Migration Guide](./docs/migration-guide.md)** - **⭐ Upgrading from v0.x to v1.0**
- [Setup Guide](./docs/setup.md) - Manual setup, custom GitHub apps, and security best practices
- [Usage Guide](./docs/usage.md) - Basic usage, workflow configuration, and input parameters
- [Custom Automations](./docs/custom-automations.md) - Examples of automated workflows and custom prompts
- [Configuration](./docs/configuration.md) - MCP servers, permissions, environment variables, and advanced settings
- [Experimental Features](./docs/experimental.md) - Execution modes and network restrictions
- [Cloud Providers](./docs/cloud-providers.md) - AWS Bedrock, Google Vertex AI, and Microsoft Foundry setup
- [Capabilities & Limitations](./docs/capabilities-and-limitations.md) - What Claude can and cannot do
- [Security](./docs/security.md) - Access control, permissions, and commit signing
- [FAQ](./docs/faq.md) - Common questions and troubleshooting

## 📚 FAQ

Having issues or questions? Check out our [Frequently Asked Questions](./docs/faq.md) for solutions to common problems and detailed explanations of Claude's capabilities and limitations.

## License

This project is licensed under the MIT License—see the LICENSE file for details.
